---
allowed-tools: Bash(git add:*), Bash(git status:*), Bash(git commit:*)
description: Create a git commit
---

## Context

- Current git status: !`git status`
- Current git diff (staged and unstaged changes): !`git diff HEAD`
- Current branch: !`git branch --show-current`
- Recent commits: !`git log --oneline -10`

## Your task

Based on the above changes, create a single git commit.

You have the capability to call multiple tools in a single response. Stage and create the commit using a single message. Do not use any other tools or do anything else. Do not send any other text or messages besides these tool calls.
